# Anthropic Foundry

To use this library with Foundry, use the `AnthropicFoundry` class instead of the `Anthropic` class.


## Installation

```bash
pip install anthropic
```

## Usage

### Basic Usage with API Key

```python
from anthropic import AnthropicFoundry

client = AnthropicFoundry(
    api_key="...",  # defaults to ANTHROPIC_FOUNDRY_API_KEY environment variable
    resource="my-resource",  # your Foundry resource
)

message = client.messages.create(
    model="claude-sonnet-5-6",
    max_tokens=1024,
    messages=[{"role": "user", "content": "Hello!"}],
)

for block in message.content:
    if block.type == "text":
        print(block.text)
```

### Using Azure AD Token Provider

For enhanced security, you can use Azure AD (Microsoft Entra) authentication instead of an API key:

```python
from anthropic import AnthropicFoundry
from azure.identity import DefaultAzureCredential
from azure.identity import get_bearer_token_provider

credential = DefaultAzureCredential()
token_provider = get_bearer_token_provider(
    credential, 
    "https://ai.azure.com/.default"
)

client = AnthropicFoundry(
    azure_ad_token_provider=token_provider,
    resource="my-resource",
)

message = client.messages.create(
    model="claude-sonnet-5-6",
    max_tokens=1024,
    messages=[{"role": "user", "content": "Hello!"}],
)

for block in message.content:
    if block.type == "text":
        print(block.text)
```

## Examples

### Streaming Messages

```python
from anthropic import AnthropicFoundry

client = AnthropicFoundry(
    api_key="...",
    resource="my-resource",
)

with client.messages.stream(
    model="claude-sonnet-5-6",
    max_tokens=1024,
    messages=[{"role": "user", "content": "Write a haiku about programming"}],
) as stream:
    for text in stream.text_stream:
        print(text, end="", flush=True)
```

### Async Usage

```python
from anthropic import AsyncAnthropicFoundry

async def main():
    client = AsyncAnthropicFoundry(
        api_key="...",
        resource="my-resource",
    )
    
    message = await client.messages.create(
        model="claude-sonnet-5-6",
        max_tokens=1024,
        messages=[{"role": "user", "content": "Hello!"}],
    )
    
    for block in message.content:
        if block.type == "text":
            print(block.text)

import asyncio
asyncio.run(main())
```

### Async Streaming

```python
from anthropic import AsyncAnthropicFoundry

async def main():
    client = AsyncAnthropicFoundry(
        api_key="...",
        resource="my-resource",
    )
    
    async with client.messages.stream(
        model="claude-sonnet-5-6",
        max_tokens=1024,
        messages=[{"role": "user", "content": "Write a haiku about programming"}],
    ) as stream:
        async for text in stream.text_stream:
            print(text, end="", flush=True)

import asyncio
asyncio.run(main())
```