# Claude Models on Google Cloud (Anthropic managed)

`AnthropicGoogleCloud` is a client for the full Anthropic API — Messages, Models,
Batches, Files, Admin, and every beta surface — served through Google Cloud. You
authenticate with Google Cloud IAM credentials, billing flows through Google
Cloud Marketplace, and model strings are the same first-party identifiers used
with the `Anthropic` client.

This client never reads `ANTHROPIC_API_KEY`, `ANTHROPIC_AUTH_TOKEN`, or
`ANTHROPIC_BASE_URL`; it authenticates with Google credentials only.

## Installation

Google auth support is an optional dependency:

```bash
pip install "anthropic[google_cloud]"
```

## Authentication

Precedence (first match wins, unless `skip_auth=True`):

1. `token_provider` — a callable returning a GCP access token, invoked on every
   request (so it can refresh internally). On the async client it may be async or
   return an awaitable; sync providers are run off the event loop.
2. `credentials` — a `google.auth` Credentials object, refreshed as needed.
3. Application Default Credentials — discovered via `google.auth.default()`,
   loaded lazily on the first request and cached for the life of the client. ADC
   covers `gcloud auth application-default login`, `GOOGLE_APPLICATION_CREDENTIALS`,
   workload identity on GKE/Cloud Run, and the GCE/Cloud Functions metadata server.

When the URL is derived, a `workspace_id` is required for every route outside
`/v1/organizations`, `/v1/user_profiles` and `/v1/compliance`; those
organization-level routes are sent to the project's organization endpoint and
need none. `skip_auth` is mutually exclusive with the credential arguments.

## Usage

### Application Default Credentials (recommended)

Run `gcloud auth application-default login` first, then:

```python
from anthropic import AnthropicGoogleCloud

client = AnthropicGoogleCloud(
    project="your-gcp-project",  # or ANTHROPIC_GOOGLE_CLOUD_PROJECT
    location="us-central1",
    workspace_id="wrkspc_...",  # or ANTHROPIC_GOOGLE_CLOUD_WORKSPACE_ID
)

message = client.messages.create(
    model="claude-haiku-5-5",
    max_tokens=1024,
    messages=[{"role": "user", "content": "Hello!"}],
)
for block in message.content:
    if block.type == "text":
        print(block.text)
```

`project` may be omitted: it is taken from an explicit `credentials=` object when
it exposes one (e.g. a service-account credential's `project_id`), or back-filled
lazily on the first request from the project ADC resolves to (a service-account
keyfile, the `GOOGLE_CLOUD_PROJECT` environment variable, or instance metadata).
If no project can be resolved — plain user ADC, an explicit `token_provider`, or
credentials without a project — the first request raises an error asking for
`project`.

### Other credential modes

<details>
<summary>Explicit <code>google.auth</code> credentials</summary>

```python
from google.oauth2 import service_account
from anthropic import AnthropicGoogleCloud

credentials = service_account.Credentials.from_service_account_file(
    "service-account.json",
    scopes=["https://www.googleapis.com/auth/cloud-platform"],
)

client = AnthropicGoogleCloud(
    location="us-central1",
    workspace_id="wrkspc_...",
    credentials=credentials,
    # project= is taken from the service account when omitted
)
```

</details>

<details>
<summary>Custom token provider</summary>

Use this when you already have a token-minting layer (a sidecar, a proxy, a
broker) and don't want the SDK to talk to `google.auth` at all:

```python
from anthropic import AnthropicGoogleCloud

client = AnthropicGoogleCloud(
    project="your-gcp-project",
    location="us-central1",
    workspace_id="wrkspc_...",
    token_provider=lambda: my_token_broker.fetch(),  # invoked on every request
)
```

On `AsyncAnthropicGoogleCloud` the provider may also be `async`.

</details>

### Streaming

```python
with client.messages.stream(
    model="claude-haiku-5-5",
    max_tokens=1024,
    messages=[{"role": "user", "content": "Hello!"}],
) as stream:
    for text in stream.text_stream:
        print(text, end="", flush=True)
```

### Async

```python
from anthropic import AsyncAnthropicGoogleCloud

client = AsyncAnthropicGoogleCloud(
    project="your-gcp-project", location="us-central1", workspace_id="wrkspc_..."
)

message = await client.messages.create(
    model="claude-haiku-5-5",
    max_tokens=1024,
    messages=[{"role": "user", "content": "Hello!"}],
)

async with client.messages.stream(
    model="claude-haiku-5-5",
    max_tokens=1024,
    messages=[{"role": "user", "content": "Hello!"}],
) as stream:
    async for text in stream.text_stream:
        print(text, end="", flush=True)
```

## Configuration

| Argument | Environment variable | Notes |
|---|---|---|
| `project` | `ANTHROPIC_GOOGLE_CLOUD_PROJECT` | Only needed when the base URL is derived; if omitted, back-filled from Google credentials on the first request. |
| `location` | — | Required only when deriving the base URL. |
| `workspace_id` | `ANTHROPIC_GOOGLE_CLOUD_WORKSPACE_ID` | Required when the URL is derived, except for organization-level routes. |
| `base_url` | `ANTHROPIC_GOOGLE_CLOUD_BASE_URL` | Overrides the derived gateway URL for every route. |
| `skip_auth` | — | For pre-authenticated proxies: skips token attachment. |
